# Your account
Source: https://claude.com/docs/government/account/overview

Check your own account details, usage limits, and active sessions in the Claude for Government web portal.

> **Who this is for:** Anyone with a Claude for Government account.

The Account portal is where you view your own details rather than manage other people. Nothing you do here affects any other user. Open the web portal in a browser at your agency's Claude for Government address followed by `/gateway`. You use Claude itself in a Claude app, such as Claude Desktop, not in this portal.

If you are a regular user with no administrative role, this is where you land immediately after signing in, and it is the only part of the web portal you will see.

> **For organization owners:** You land in the organization admin area instead when you sign in. You can reach your own account pages at any time from the **Switch to user view** link in the page footer.

## What's here

<video aria-label="Video walkthrough: Your account, usage limits, and getting help" />

Video: Your account, usage limits, and getting help (1 min 16 s). Narrated with an AI-generated voice, with on-screen captions.

> [accordion] Transcript
>
> Your account pages are in the web portal. In a browser, open your agency's Claude for Government address followed by /gateway, and sign in. Account shows who you are and what access you have.
>
> Usage shows how much of your allowance you have used, and when it resets. If a limit fills, your access pauses until it resets.
>
> Sessions lists every place you are signed in. To sign one out, select Sign out on its row.
>
> In the app, your session ends after a period of inactivity that your agency sets. Claude Desktop then asks you to sign in again.
>
> Select the Sign in again button. Your browser opens. Finish signing in there, and the app reconnects. Your chats stay on your computer.
>
> If something isn't working, your help desk may ask for a diagnostic report. In Claude Desktop, you make one from the Help menu, under Troubleshooting.
>
> Export it to a file, then review it before you attach it to your ticket, so you know what you are sharing.
>
> Ask your organization's owner about your access or allowance, and your IT help desk about the app.

* The [**Account**](/docs/government/account/profile) tab shows who you are, including your name, email address, organization, role, and seat tier.
* The [**Usage**](/docs/government/account/usage) tab shows how much of your personal allowance you have used and when it next resets.
* The [**Sessions**](/docs/government/account/sessions) tab lists every browser and Claude application where you are currently signed in, with the option to sign any of them out remotely.

## The page footer

At the bottom of every page in this portal you will find your email address and a **Sign out** button. Signing out from the footer ends the session you are currently using. Whether your next sign-in asks for your credentials depends on your agency's single sign-on setup.

> **For organization owners and tenant administrators:** The footer also includes a **Switch to admin view** link that takes you back to the administrative area.

## Make a diagnostic report

If your help desk asks for a diagnostic report, open Claude Desktop, go to **Help > Troubleshooting > Generate Diagnostic Report**, and click **Export to file**. On Windows and Linux, **Help** is in the application menu (☰). Review [what the report contains](/docs/third-party/claude-desktop/installation-troubleshooting#generate-a-diagnostic-report) before you share the file.