# Account
Source: https://claude.com/docs/government/account/profile

Check the email, organization, role, and seat tier on your Claude for Government account, who to ask to change each one, and what to do with no seat.

> **Who this is for:** Anyone with a Claude for Government account.

The **Account** tab shows who you are signed in as and what access you have been given. Your details on this page are read-only.

## What you'll see

The table shows what each field means and who to ask when it is wrong.

| Field | What it means | Who to ask |
| - | - | - |
| **Email** | The address you sign in with. Your name and email come from your agency's directory. | The team that runs your agency's identity provider or directory |
| **Organization** | The organization you belong to within your agency's [tenant](/docs/government/overview#how-your-deployment-is-organized). Users cannot move themselves between organizations. | Your organization's owner, who can pass the request to a tenant administrator |
| **Role** | What you are allowed to manage. **User** means you can use Claude but do not administer anything. **Owner** means you can manage your organization's users, seats, and settings. **Primary Owner** is the same as Owner with a few additional [safeguards](/docs/government/org-admin/users#change-a-role). | Your organization's owner |
| **Seat tier** | How much Claude usage you get (shown on the [Usage](/docs/government/account/usage) tab) and which Claude models you are allowed to use | Your organization's owner |

## If your seat tier says "No seat assigned"

Without a seat tier you can sign in and see the portal, but you cannot send any messages to Claude, and the [Usage](/docs/government/account/usage) tab will show "No seat tier assigned" instead of your allowance. Ask your organization's owner to assign you a seat.

> **For organization owners:** When you view your own profile with no seat, the page links you straight to **Admin → Users** so you can assign yourself one. Being an owner does not give you a seat by itself, because administrative access and Claude usage are granted separately. Seats can also be [assigned automatically](/docs/government/org-admin/seats#how-seats-are-assigned-automatically).