# Sessions
Source: https://claude.com/docs/government/account/sessions

See every place you are signed in to Claude for Government, sign any of them out, and check how long sessions last and what ends them.

> **Who this is for:** Anyone with a Claude for Government account.

A session is created each time you sign in, whether that is in a web browser or in one of the Claude applications. The **Sessions** tab in the [web portal](/docs/government/account/overview) lists your active sessions and lets you sign out of any of them remotely.

## What each row shows

Each row is one active sign-in, and shows which kind of application it is for, how it was established, and when it started. The one you are using right now is labeled **this session**. These are some of the ways a session is established:

* **Single sign-on** means you authenticated through your agency's identity provider.
* **Device pairing** means a sign-in from a Claude application was approved in a browser, linking that application to your account.
* **Email link** means a one-time link was sent to your inbox and followed to sign in. Only Primary Owners and tenant administrators can [sign in this way](/docs/government/tenant-admin/identity-and-access#emailed-sign-in-link).

## What is not shown

The list does not include IP addresses, locations, device names, or browser details. You can tell a browser session from an application session and you can see when each one started, but you cannot tell two browser sessions apart by device.

## How long sessions last

A session expires after a period of inactivity, and the browser tab or application then prompts you to sign in again. Your agency or organization can change that period with the [**Session idle timeout**](/docs/government/config/settings#session-idle-timeout) setting.

Your agency or organization can set a [maximum session length](/docs/government/config/settings#maximum-session-length) in addition to the idle timeout. When a session reaches that length, it expires even if you have been using it the whole time, and the browser tab or application prompts you to sign in again. Sessions that expire either way drop off this list automatically.

The web portal warns you before your browser session expires, so that you don't lose unsaved changes. If the idle timeout is near, select **Stay signed in** to keep working. If the maximum session length is near, the warning has no such button, so save your changes before the session ends. After it ends, select **Reload** and sign in to get back to the page you were on.

If neither limit ends your session first, Claude Desktop asks you to sign in again once 30 days have passed since you last signed in to it on that computer.

Sessions can also end early, for example in these ways:

* You sign one out from this page.
* You use the **Sign out** button in the page footer, which ends the session you are currently using.
* An administrator signs you out everywhere, which ends every session you have.
* Your agency moves you to another organization, which ends the sessions you already have.
* An administrator deactivates your account or your organization, which immediately invalidates every session you have.

You can have up to six active sessions in each Claude application, such as Claude Desktop. You can also have up to three browser sessions in total. If a new sign-in goes over one of these limits, Claude for Government ends your session of the same kind that expires soonest.

## Signing out of other sessions

* To end one session, select **Sign out** on its row.
* To end everything except the one you are using, select **Sign out *N* other sessions** below the list.

Neither of these affects the session you are currently using, and there is no confirmation prompt; the session is revoked as soon as you select the button.

### What actually happens when you sign out another session

The other browser or application is not sent a live message, but it is refused the next time it tries to use that session and asks for a new sign-in. A request that was already in flight at the instant you revoked may finish, but nothing new can start.

Signing out another session from this page does not touch your agency's single sign-on session, so if the person at that other computer tries to sign back in, the identity provider may still let them straight through without re-entering a password. If that is a concern (for example, you left a shared computer signed in), sign the session out here first, then contact your agency's identity team to end the single sign-on session.

## If you see a session you don't recognize

Sign it out from here right away. You can use **Sign out *N* other sessions** if you want to be certain you have cleared everything. If an unrecognized session reappears after you have done so, or anything else about the list looks wrong, report it to your organization's administrator so they can investigate through your agency's identity system.