# Usage
Source: https://claude.com/docs/government/account/usage

Check how much of your Claude allowance you have used and when it resets, and what to do when you hit a usage limit or your organization runs out of credits.

> **Who this is for:** Anyone with a Claude for Government account.

To check how much of your Claude allowance you have used, sign in to the [web portal](/docs/government/account/overview) in your browser and open the **Usage** tab.

> [!NOTE]
>
> In Claude Desktop 4.23118.0 or later, you can also go to **Settings > Usage**. Under **Your usage limits**, **Current session** is your 5-hour window and **Weekly limit · All models** is your 7-day window.

## How limits work

Your seat tier (the allowance package an administrator has assigned to you) gives you two windows that run at the same time:

* The **5-hour window** limits how much you can use in a short burst.
* The **7-day window** limits how much you can use across a whole week.

Both windows refill automatically on their own schedules, so you never need to do anything to get your allowance back.

Usage is not counted in messages. Each message to Claude consumes an amount of your allowance proportional to how much work it takes to answer. A short question in a new conversation uses very little, while a long conversation or a request that produces a lot of output uses more.

If you cancel or close a response while it is still being written, that message still counts against your allowance. If a request fails because of a problem on the service side before Claude starts responding, the allowance it would have used is given back to you automatically.

## Usage limit warnings

In Claude Desktop 19.56994.0 or later, you'll see a warning soon after you've used 90% of your 5-hour limit or 75% of your 7-day (weekly) limit. The 5-hour warning can appear as early as 75%. Warnings appear above the message box in Chat, Cowork, and Code. If you reach either limit, the app tells you which one and when it resets.

During a large task, you might reach a limit before you see a warning. These warnings are only for your personal limits. They don't cover your organization's [credit balance or spend cap](#when-a-limit-fills-up).

## When a limit fills up

If **either** window reaches 100%, your Claude access pauses until that window resets. While paused you can still sign in and browse the portal, but you cannot send new messages. While a limit is full, a dot marks the **Usage** tab.

This page shows your personal limits only. If you are on a [self-managed seat tier](/docs/government/org-admin/seat-tiers), your organization also draws from a shared credit balance. If that balance runs out or your organization reaches a spend cap your tenant administrator set, you cannot send new messages even though nothing on this page looks full.

In either case, tell your organization owner. A spent balance is resolved by Anthropic adding credits to the account. A reached spend cap clears when the cap resets or when a tenant administrator raises it.

## Reading the reset times

The text beneath each window's label shows its state:

* **Resets …** means the window is running.
* **Starts when a message is sent** means no window is running.

The page does not refresh on its own while you have it open. Select the refresh icon next to **Last updated** to pull the latest figures.

## Make your usage go further

Claude rereads the conversation every time you send a message, so long conversations use up your allowance faster. Here's how to make it last.

* **Finish long work in one sitting.** After a break, your first message in a long conversation can use much more. If you don't need the earlier messages, start a new conversation.
* **Start a new conversation for unrelated work.** For example, if you reviewed a contract this morning and need a meeting agenda this afternoon, start fresh.
* **Pick the [model](/docs/government/desktop/models) before you start.** For simple work, choose a [smaller model](https://platform.claude.com/docs/en/models/overview#latest-models-comparison) or a lower **Effort** level in Claude Desktop's model picker. Changing either in a long conversation can use extra allowance.
* **Point Claude to the part you need.** Paste only the paragraphs you need. If you attach a long file, tell Claude which section to read.
* **Say what you need in the first message.** Tell Claude what you want, who it's for, and how long it should be. That saves you from going back and forth.

## If you keep hitting limits

Your organization owner can move you to a seat tier with a larger allowance. When an administrator changes your seat tier, the usage you have already accumulated in each window carries over; what changes is the size of the allowance it is measured against. On a self-managed seat tier, your organization owner can also [reset your usage limits](/docs/government/org-admin/users#reset-usage-limits).

## If the page says "No seat tier assigned"

You do not have a seat yet, so there is no allowance to show and you cannot send messages to Claude. Ask your organization owner to assign you one.